# Connectors, skills, and plugins
Source: https://claude.com/docs/extend/overview

Choose how to customize Claude: MCP connectors give it access to your tools, skills teach it how you do a task, and plugins package both as one install.

You can customize Claude with [MCP connectors](/docs/connectors/getting-started), [skills](/docs/skills/overview), and [plugins](/docs/plugins/overview). MCP connectors give Claude access to a tool or data source, and skills teach it how to do a task the way you or your team does it. Plugins package skills, MCP connectors, commands, and agents into one unit that you can install once and share with others.

You add all three in claude.ai or the Claude desktop app from [**Customize**](https://claude.ai/customize) in the sidebar, or **Plugins** if the sidebar shows that instead. [Plugin feature support across platforms](/docs/plugins/platform-support) lists which parts of a plugin work in chat, Cowork, and Claude Code.

> [!NOTE]
>
> If you want to make a connector or plugin for other people to install, see [Build for Claude](/docs/build/overview). Anyone on a paid Claude plan can submit one to Anthropic's directory for review without applying to a partner program first; on Team and Enterprise, an Owner submits it.

## Choose plugins, connectors, or skills

Each card below leads to the setup page for one of the three. The last card is for Owners who manage plugins for a Team or Enterprise organization.

> [card] [Plugins](/docs/plugins/overview)
>
> Add a set of connectors, skills, and commands with one install, such as everything for one tool, or your team's standard setup.

> [card] [MCP connectors](/docs/connectors/getting-started)
>
> Give Claude access to a tool or data source, such as your files, calendar, issue tracker, or an internal API.

> [card] [Skills](/docs/skills/how-to)
>
> Have Claude do a task a particular way, such as your release-note format, your contract checklist, or your weekly report.

> [card] [Plugins for your organization](/docs/plugins/admin)
>
> If you're an Owner on a Team or Enterprise plan, choose which plugins members can add, install some for everyone, and add your organization's own.

## Compare connectors, skills, and plugins

* **[MCP connectors](/docs/connectors/getting-started)** connect Claude to an external service, such as your files, calendar, issue tracker, or an internal API, so Claude can read from it and act in it. Each one is a connection to an MCP server, which the service runs so Claude can reach it. [Your connectors](https://claude.ai/customize/connectors/yours) lists the ones you've added
* **[Skills](/docs/skills/overview)** are written instructions, optionally with scripts and reference files, that Claude loads when the task you give it calls for them. Use a skill when you want Claude to follow your process for a task
* **[Plugins](/docs/plugins/overview)** are installable packages. One plugin can hold skills, MCP connectors, commands you run by name, and agents Claude delegates parts of a task to. You can add a skill or a connector on its own. Use a plugin when you want several of them installed and shared as one unit

When a plugin exists for a product you use, it bundles that product's connector with the skills that use it. After you add the plugin, you sign in to its connector from the plugin's page.

The diagram shows where each of the three acts when you send one request.

![Diagram read left to right. You ask in chat, Cowork, or Claude Code, and the request goes to Claude. A skill, written instructions with your steps, format, or checklist, feeds into Claude, which reads it when your request needs it. Claude calls a connector, a connection to the service's MCP server, which reads and acts in a service you use: your tools and data, such as files, calendar, chat, an issue tracker, internal APIs, and more. A dashed wrapper labeled plugin, optional, encloses the skill and the connector, captioned one package for both.](https://mintcdn.com/claude-ai/-njlLvrWxFCRdJVz/images/extend/how-connectors-skills-plugins-fit.svg?fit=max\&auto=format\&n=-njlLvrWxFCRdJVz\&q=85\&s=372738e15abde6a69704ebf43b5472f0)

## Where your connectors, skills, and plugins are available

Connectors, skills, and plugins you add in claude.ai or the desktop app are saved to your account, so you have them in chat on the web, desktop, and mobile wherever you sign in. Claude Code picks them up when you sign in there with the same account. A plugin on your account also loads in your Cowork tasks. Plugins you install from the Claude Code command line aren't added to your account.

In chat, you can use a plugin's skills, commands, and connectors. Cowork and Claude Code also run its agents. [Plugin feature support across platforms](/docs/plugins/platform-support) lists each component by app.

## Next steps

* [Add your first connector](/docs/connectors/getting-started): connect one from the directory and use it in a conversation
* [Skills overview](/docs/skills/overview): turn on a skill Anthropic provides or add one of your own
* [Plugins](/docs/plugins/overview): find a plugin and add it to your account
* [Plugin feature support across platforms](/docs/plugins/platform-support): check whether a plugin's parts work where you use Claude
* [Build for Claude](/docs/build/overview): build a plugin or MCP server for other people and list it in Anthropic's directory